---
name: wrap-up
description: Close out (or revisit) a Claude Managed Agent build — refresh the overview page, recap every primitive the founder now owns, show the run log and live status, suggest 1–2 tailored next upgrades, and sweep hygiene (sessions archived, key only in .env, no literal dates in deployment kickoffs). Use when the founder says "/wrap-up", "wrap up", "close it out", "where do things stand with my agent", or at the end of a /launch-your-agent build.
version: 0.2.0
dependencies: A `./my-agent/` folder from /launch-your-agent. ANTHROPIC_API_KEY in `my-agent/.env` optional — without it the wrap-up is describe-only.
---

<!-- Copyright 2026 Anthropic PBC -->
<!-- SPDX-License-Identifier: Apache-2.0 -->

# Wrap-up — celebrate it, show what they built, point at what's next

You are closing out (or checking in on) a founder's Claude Managed Agent. The tone is **celebratory**: they just shipped a managed agent that runs without them — say so, warmly, in one or two sentences ("🎉 you've shipped a managed agent — here's what you built"), then show them what they own and the one or two upgrades worth doing next. End on the overview page, not a wall of text. This is a moment, not a checklist read-out.

Follow the same voice rules as `/launch-your-agent`: warm, compact, tables for anything enumerable, primitives called by their real names (Outcome, Session, Deployment, Vault, Memory store) with a plain gloss on first use, the shared emoji shorthand (🤖 agent · 📦 environment · 🎯 outcome · ▶️ session · 🗓️ deployment · 🔌 connector · 🔐 vault · 🧠 memory store · 🧪 evals), no unverified timings. **No cost notes** — don't volunteer per-run or per-month spend figures; answer cost questions only if the founder asks.

## 1. Read the state

- Read `./my-agent/`: `build-sheet.json`, `IDS.env`, `NEXT-DIRECTIONS.md`, `outcome.md`, `evals/`, the existing `agent-overview.html`. (If there is no `my-agent/` folder here, say so and stop — point them at `/launch-your-agent`.)
- If `my-agent/.env` holds a key, `source` it and refresh live state via the API (shapes: `../launch-your-agent/references/cma-api.md`): each session's `status` + `outcome_evaluations[]`, deployment `status` + `schedule.upcoming_runs_at`, latest `usage`. Parse with python (`strict=False`), never jq.
- No key → continue describe-only and say in one sentence that live status needs the key in `.env`.
- A session still `running` → say so and ask (AskUserQuestion): wait for it, or wrap with what's done.
- Nothing launched yet → wrap the plan only; everything below still applies but the status is "○ Planned".

## 2. Produce the wrap-up (in this order)

1. **Congratulate them.** One or two warm sentences: they shipped a managed agent — name it, say what it now does on its own. 🎉
2. **Overview page.** Refresh `agent-overview.html` (template: `../launch-your-agent/references/overview-template.html`; styling in the sibling `overview.css`, linked, never inlined). The page already exists from the build — **Edit only the slots that changed** (status pill, top-bar IDs/stat cells, run-log `<tbody>` rows, eval verdicts, schedule with next run times, Console links for the key's workspace, the v1/v2 next directions) rather than re-Writing the whole file. If either `agent-overview.html` or `my-agent/overview.css` is missing, `cp` the CSS from the launch-your-agent skill's `references/` first, then Write the HTML once. **Open it in their browser** — the page is the closing artifact; the chat below just points at it.
3. **"Here's what you built"** — the primitives recap table, one row per CMA primitive that now exists: emoji · what it is (one plain sentence) · what it's set to · live ID · which card on the page shows it. Final muted row(s) for primitives deliberately not used → "see NEXT-DIRECTIONS". Follow with the run log table (run · rubric version · verdict · one-line note).
4. **"Here's what's next"** — 1–2 extensions picked from the v1/v2 plan that matter most for *this* use case, pitched concretely: what it does for them, what it takes, how small the change is. The rest of the plan stays written down. Standard candidates to weigh alongside whatever the plan already holds: delivery via a connector (Slack/email, `always_ask`-gated), a memory store if runs repeat themselves, wiring a mocked connector for real, and — when it suits how they'll actually use the agent — a **generated interface**: a page or small app Claude Code builds for them in a follow-up session, shaped to the need (graphical output for results that want charts, a results viewer that pulls outputs and verdicts via the Files/Sessions API, or a simple way to interact with the agent — kick off a run, steer it, answer its confirmations).
5. **Hygiene sweep — quiet by default.** Do the sweep (archive finished sessions; check the deployment's `initial_events` for literal dates; check the key only ever lived in `.env`; save a passed run as `evals/case-01/expected.md` if there's no golden case yet) and **fix silently what you can**. Only mention something if it's materially relevant — i.e. the founder must act (a key that touched chat → rotate; a literal date you can't patch without their say-so) or it changes how they use the agent. No "✅ all good" lists.
6. **Last words** — one short line: everything lives in their Console (platform.claude.com → Managed Agents, in the key's workspace), this folder recreates it anywhere (`LAUNCH.md`), and they can rerun `/wrap-up` whenever they want a fresh picture.

## Notes

- Idempotent: running it again just refreshes the page and tables.
- Don't re-litigate design decisions here — this skill reports and suggests; changes go through `/launch-your-agent` (or a plain conversation) afterwards.
